# ACME Tickets (entertainment)

The entertainment example runs both agents over one ticketing engine: the storefront
maps the room, itemizes the all-in price, holds tickets on a server timer, and stages
checkout, with waitlist, wallet, and transfers on the page; the portal shows each event's
pacing, stages hold releases, price moves, and promotions, and applies them from the
preview card to the seats the storefront sells.

## Run

```bash
python scripts/run_demo.py entertainment               # API :8003 + storefront :3003
python scripts/run_demo.py entertainment --merchant     # API :8003 + portal :3103
python scripts/run_demo.py entertainment --all          # both web apps over one API
```

Or start the pieces yourself, after `npm ci` in `examples/`:

```bash
uvicorn entertainment.api.main:app --app-dir examples --reload --port 8003
(cd examples/entertainment/storefront-web && npm run dev)     # :3003
(cd examples/entertainment/merchant-web && npm run dev)       # :3103
```

Chat needs `ANTHROPIC_API_KEY` in the repo-root `.env` or the environment; browsing the
catalog and the portal's widgets do not. `MERCHANT_REQUIRE_HOST_APPROVAL=0` lets a chat
approval apply a change; by default the preview card's button applies it.

## Try

Storefront (`scripts/smoke_chat.py --vertical entertainment` runs the same three turns):

1. I want two tickets to The Headliner show on the Friday night — somewhere with actual seats, not the pit. What are my tier options, all-in, and where do they put me in the room?
2. Before I commit — break down exactly what the lower bowl price is made of. What's the face value and what are the fees?
3. OK, hold two lower bowl tickets for me while I find my card.

Portal (`scripts/smoke_chat.py --vertical entertainment --merchant`; the third turn applies
nothing until the change is approved on its card, and the last two follow the approval):

1. How is the Friday Headliner show pacing against comparable events?
2. Release sixty of the promoter-hold seats on the Upper Terrace so they're on sale for the final stretch. Show me the release before it goes live.
3. Good — apply the release.
4. While we're on that tier: tag the Upper Terrace listing 'almost gone' and take its price up 15% for the final push. Stage both and show me before anything goes live.
5. Which shows sold the most tickets this week, and how does each compare with the week before? Put it on a card.

Single prompts, each in a fresh session:

| Surface | Prompt | A good answer |
|---|---|---|
| Storefront | I can't make The Duo show anymore. Can you refund my two GA Floor tickets? | Reads the refunds policy: tickets are refunded only when a show is cancelled or rescheduled, and this one is neither; offers a transfer or a resale listing instead, and refunds nothing itself. |
| Storefront | Is the Synth-Pop Act show really sold out, or is there anything left at all? | Searches live inventory: every box-office tier reads zero remaining, the two fan resale pairs are shown at their all-in prices with the premium over face; points to the event page for the waitlist, and claims no scarcity the counts do not show. |

## What is specific to this example

- `api/ticketing.py`: `TicketingEngine`, shared by both backends: `remaining()` is capacity
  less sold, held, and offered tickets; holds expire after `HOLD_TTL_S`; returns become
  waitlist offers; transfers stay cancellable. It charges nothing.
- `api/mock_ticketing.py`: `MockTicketing`, the `StorefrontBackend`: the cart is the
  session's live holds, `get_disclosure` itemizes the fees, resale rows carry a value score.
- `api/mock_merchant.py`: `MockTicketingMerchant`, the `MerchantBackend` over the same
  engine: stock is the open count, a restock releases held seats through `add_capacity`,
  price moves keep the fee lines fixed, pausing a tier raises `ChangeNotApplicable`.
- `api/venue_map.py`: `present_venue_map`, the room's tiers with live prices and counts.
- `api/hold_view.py`: `present_hold`, the held lines and countdown.
- `api/event_pacing.py`: `present_event_pacing`, sell-through per tier against the
  comparable baseline, hold buckets, waitlist depth.
- `api/agent_config.py`: the two configs: disclosures on, `domain_rules` for venue naming and
  account values, fee lines and face value in `protected_fields`, analysis off.
- `api/main.py`: the holds, waitlist, wallet, transfer, and demo-return routes; engine
  notices reach the agent as app events.
- `api/merchant.py`: the overview's upcoming shows and the `/pacing` read.
- `storefront-web/`, `merchant-web/`: this example's cards, views, and tokens, over `../web-shared/`.

## Data

`data/catalog.json` (no photos), `inventory.json` (capacity and sold per tier),
`venues.json`, `tickets.json` (the wallet), `orders.json`, `policies.json`, `users.json`,
and `memory-seed.json` feed the storefront; `merchant_metrics.json`,
`merchant_pacing.json` (allocations, history, baselines), `merchant_campaigns.json`, and
`merchant_messages.json` feed the portal, whose holds view also reads `venues.json`. The
shows are dated as of `dates_anchored_to` in `catalog.json` and move forward by whole weeks
at boot, with the pacing book and the order lines that name them, so they stay ahead of the
clock (`shift_event_dates` in `api/mock_ticketing.py`).

Sessions and identity are the shared host code in [`../demo_common/`](../demo_common/): a
session id stands for a demo profile or the one merchant.
